---
title: Claude Opus 4.7
url: https://platform.claude.com/docs/en/models/opus-4-7/overview
description: "Claude Opus 4.7 reference: lifecycle status, model IDs on every platform, context window, output limits, pricing, and migration resources. Claude Opus 4.7 is a legacy model; Claude Opus 5.6 is the current Opus model."
---

**Legacy.** Released April 16, 2026.

Although Claude Opus 4.7 is still available, you should consider migrating to Claude Opus 5.6. [See Claude Opus 5.6](https://platform.claude.com/docs/en/models/opus-5-6/overview) · [Migrate to Claude Opus 5.6](https://platform.claude.com/docs/en/models/opus-5-6/migration-guide#migrating-from-claude-opus-47)

Model ID: `claude-opus-4-7`

Context window: 1M tokens · Max output: 128K tokens · Input pricing: $5 / MTok · Output pricing: $25 / MTok

[Announcement](https://www.anthropic.com/news/claude-opus-4-7)

## How it compares to the current lineup

| Model | Context | Max output | Price / MTok | Thinking | Default effort | Knowledge cutoff |
| :---- | :---- | :---- | :---- | :---- | :---- | :---- |
| [Claude Fable 5.2](https://platform.claude.com/docs/en/models/fable-5-2/overview) | 1M | 128K | $8 / $40 | Adaptive (always on) | `high` | Jun 2026 |
| [Claude Opus 5.6](https://platform.claude.com/docs/en/models/opus-5-6/overview) | 1M | 128K | $4 / $20 | Adaptive (always on) | `medium` | Oct 2026 |
| **Claude Opus 4.7** (this model) | 1M | 128K | $5 / $25 | Adaptive | `high` | Jan 2026 |
| [Claude Sonnet 5.6](https://platform.claude.com/docs/en/models/sonnet-5-6/overview) | 1M | 128K | $2 / $10 | Adaptive (always on) | `medium` | Oct 2026 |
| [Claude Haiku 5.5](https://platform.claude.com/docs/en/models/haiku-5-5/overview) | 1M | 128K | From $0.10 / $0.50 | Adaptive | `medium` | Jun 2026 |

* **Context:** 1M tokens is roughly 555k words or 2.5M Unicode characters on the current tokenizer (introduced with Claude Opus 4.7); models before it fit about 750k words in 1M tokens. 200k tokens is roughly 150k words.
* **Max output:** Synchronous Messages API limit. On the Message Batches API, Claude Opus 5.5, Claude Opus 5, Claude Sonnet 5.5, Claude Sonnet 5, Claude Haiku 5.5, Claude Opus 4.8, Claude Opus 4.7, Claude Opus 4.6, and Claude Sonnet 4.6 support up to 300k output tokens with the output-300k-2026-03-24 beta header.
* **Price / MTok:** Input / output, base price per million tokens. Batch API requests are 50% off; prompt caching reads cost 10% of the base input price (2.5% on Claude Fable 5.2, Claude Mythos 5.2, Claude Fable 5.1, and Claude Mythos 5.1, 5% on Claude Opus 5.6, Claude Opus 5.5, Claude Sonnet 5.6, and Claude Sonnet 5.5). See Pricing for the full list.
* **Thinking:** Adaptive thinking lets the model decide how much to think, steered by effort. Extended thinking is the manual budget\_tokens mode on earlier models.
* **Default effort:** The effort parameter’s default on the Claude API. Models without a value don’t support the parameter.
* **Knowledge cutoff:** Reliable knowledge cutoff: the date through which the model’s knowledge is most extensive and reliable.

## Specifications

### Model IDs

| Platform | Model ID |
| :---- | :---- |
| Claude API | `claude-opus-4-7` |
| [Amazon Bedrock](https://platform.claude.com/docs/en/build-with-claude/claude-in-amazon-bedrock) | `anthropic.claude-opus-4-7` |
| [Amazon Bedrock (bedrock-runtime)](https://platform.claude.com/docs/en/build-with-claude/claude-on-amazon-bedrock-legacy) | `global.anthropic.claude-opus-4-7` |
| [Claude Models on Google Cloud (Google managed)](https://platform.claude.com/docs/en/build-with-claude/claude-models-on-google-cloud/google-managed) | `claude-opus-4-7` |
| [Microsoft Foundry](https://platform.claude.com/docs/en/build-with-claude/claude-in-microsoft-foundry) | `claude-opus-4-7` |
| [Claude Platform on AWS](https://platform.claude.com/docs/en/build-with-claude/claude-platform-on-aws) | `claude-opus-4-7` |
| [Claude Models on Google Cloud (Anthropic managed)](https://platform.claude.com/docs/en/build-with-claude/claude-models-on-google-cloud/anthropic-managed) | `claude-opus-4-7` |

### Pricing

| Feature | Value |
| :---- | :---- |
| Input | $5 / MTok |
| Output | $25 / MTok |
| [5m cache write](https://platform.claude.com/docs/en/build-with-claude/prompt-caching) | $6.25 / MTok |
| [1h cache write](https://platform.claude.com/docs/en/build-with-claude/prompt-caching) | $10 / MTok |
| [Cache read](https://platform.claude.com/docs/en/build-with-claude/prompt-caching) | $0.50 / MTok |
| [Batch API](https://platform.claude.com/docs/en/build-with-claude/batch-processing) | 50% discount on input and output |

[Full price list](https://platform.claude.com/docs/en/about-claude/pricing)

### Capabilities

| Feature | Value |
| :---- | :---- |
| [Context window](https://platform.claude.com/docs/en/build-with-claude/context-windows) | 1M tokens |
| Max output | 128K tokens |
| [Max output (Batch API, beta)](https://platform.claude.com/docs/en/build-with-claude/batch-processing#extended-output-beta) | 300K tokens |
| [Thinking](https://platform.claude.com/docs/en/build-with-claude/thinking) | Adaptive |
| [Default effort](https://platform.claude.com/docs/en/build-with-claude/effort) | `high` |
| Input → output | Text and images → text |
| Reliable knowledge cutoff | Jan 2026 |
| Training data cutoff | Jan 2026 |

### Availability

| Feature | Value |
| :---- | :---- |
| [Status](https://platform.claude.com/docs/en/about-claude/model-deprecations) | Active (legacy) |
| Released | April 16, 2026 |
| Retirement | Not sooner than April 16, 2027 |
| Platforms | Claude API, [Amazon Bedrock](https://platform.claude.com/docs/en/build-with-claude/claude-in-amazon-bedrock), [Amazon Bedrock (bedrock-runtime)](https://platform.claude.com/docs/en/build-with-claude/claude-on-amazon-bedrock-legacy), [Claude Models on Google Cloud (Google managed)](https://platform.claude.com/docs/en/build-with-claude/claude-models-on-google-cloud/google-managed), [Microsoft Foundry](https://platform.claude.com/docs/en/build-with-claude/claude-in-microsoft-foundry), [Claude Platform on AWS](https://platform.claude.com/docs/en/build-with-claude/claude-platform-on-aws), [Claude Models on Google Cloud (Anthropic managed)](https://platform.claude.com/docs/en/build-with-claude/claude-models-on-google-cloud/anthropic-managed) |

## Resources

<CardGroup cols={3}>
  <Card title="Migrate to Claude Opus 5.6" icon="arrows-left-right" href="https://platform.claude.com/docs/en/models/opus-5-6/migration-guide#migrating-from-claude-opus-47">
    What changes when moving from Claude Opus 4.7 to Claude Opus 5.6.
  </Card>

  <Card title="Claude Opus 5.6" icon="arrow-right" href="https://platform.claude.com/docs/en/models/opus-5-6/overview">
    The current Opus model: overview, specs, and resources.
  </Card>
</CardGroup>

## Reference

<CardGroup cols={3}>
  <Card title="System prompt" icon="text" href="https://platform.claude.com/docs/en/release-notes/system-prompts/overview#claude-opus-4-7">
    The system prompt Claude Opus 4.7 uses on claude.ai and the Claude apps.
  </Card>

  <Card title="System card" icon="file" href="https://www.anthropic.com/claude-opus-4-7-system-card">
    Safety evaluations and deployment decisions for Claude Opus 4.7.
  </Card>

  <Card title="Pricing" icon="coins" href="https://platform.claude.com/docs/en/about-claude/pricing">
    Full price list, including batch discounts and prompt caching rates.
  </Card>

  <Card title="Model IDs and versioning" icon="fingerprint" href="https://platform.claude.com/docs/en/about-claude/models/model-ids-and-versions">
    How model IDs, aliases, and pinned snapshots work.
  </Card>

  <Card title="Model deprecations" icon="clock" href="https://platform.claude.com/docs/en/about-claude/model-deprecations">
    Lifecycle status and retirement commitments for every Claude model.
  </Card>
</CardGroup>